A short checklist for your first two weeks, with links to go deeper. Start soon, but start small.
Getting started checklist
- Pick one collaboration space, three to five people, and one agent.
Start with a small team that has a project to complete together. Teams with high trust work best for initial experimentation. - Configure a multiplayer agent.
There are lots of ways to do this, the most common being Claude Tag(opens in new tab) ↗ or the Claude Managed Agents API(opens in new tab) ↗. - Make all the ways the team works open and shared by default.
If a decision happens in a meeting or a DM, someone posts it the same day. For an agent, if it isn't written down and accessible, it doesn't exist. Why working in public matters(opens in new tab) ↗ - Write the roster, agents included.
List every recurring job and give each job one owner. Ask the agent to propose the list from what it can read, then let people decide. Defined roles with the right tools(opens in new tab) ↗ - Write down the north star and pin it where the agent can read it.
A north star is an ambitious goal that's measurable. People set the north star and agents help work towards it. - Give the agent one visible job first.
A morning briefing shared to the entire team is a great task to start with. For the first few days, a person should review the briefing and give the agent feedback on its effectiveness. How Slack's teams started(opens in new tab) ↗ - Build checks that agents can use.
For every task you ask an agent to do, give it a rubric for what "passing" looks like. This scales trust the most quickly between humans and agents. - Extend trust a step at a time, per kind of task.
After the agent has handled one kind of task well several times in a row, widen what it may do on that task. Build trust over time(opens in new tab) ↗ - Teach the agent your way of working.
When you explain the same thing twice, turn it into written instructions for the agent. Tutorial: teach Claude your way of working using skills(opens in new tab) ↗ - Use a weekly retro to improve your process.
Have agents and humans share what's working and what requires adjustment at the end of every week. Ask the agents on your team to save these so other agents can use them later.
Go deeper
- Building effective human-agent teams(opens in new tab) ↗
The post this course is built on: the four practices and the five readiness questions. - Turning conversation into knowledge: how Slack builds human-agent teams(opens in new tab) ↗
How one company's teams started small and grew trust. - Academy course: AI Capabilities and Limitations(opens in new tab) ↗
A working picture of what the models behind these agents can and cannot do. - Academy course: AI Fluency: Framework & Foundations(opens in new tab) ↗
The habits of working well with AI that every teammate brings to the shared room. - Academy course: Introduction to agent skills(opens in new tab) ↗
For engineering teams: how written skills let an agent reuse your team's ways of working. - Docs: Claude Code in Slack(opens in new tab) ↗
For engineering teams: an agent that works from your team's Slack channels. - Docs: Agent Skills overview(opens in new tab) ↗
The technical reference behind skills, for whoever sets the agent up. - Academy tutorial: What is Claude Managed Agents?(opens in new tab) ↗
For whoever will build your team's agent: a four-minute look at how Claude can run an agent with its own tools and memory.
What's next
Congratulations, you've explored what it takes to build a healthy human-agent team. Most of these practices were healthy team habits long before agents, but agents make them costlier to skip. Check your learning in the next lesson with a short quiz.