Loading
In this lessonBy the end, you’ll be able to
  • Apply the four principles of healthy human-agent teams: clear roles, a written north star, gradual release, and the right information access
  • Explain how work changes when your team moves from single-player AI to multiplayer AI

The best human-agent teams use very intentional team practices and norms.

A human-agent team in action

Loading

The best human-agent teams have clear roles, a written north star, the right information access, and trust. While all of these things also support teams without agents, adding agents to the team makes them even more important. Because the rate of task completion on human-agent teams tends to be higher, the cost of misalignment and error is also higher. Setting the stage for success is critical.

Try it: run your own launch

The north star is set. Decide who does each job and see how the week goes.

Loading

Key takeaways

  • Work in public and give agents broad context. For an agent, if it isn't written down and accessible, it doesn't exist.
  • Every human and agent gets a defined role with the right tools for the job. One roster, one set of artifacts, and one working space, with human judgment on the most important decisions.
  • Set a north star to make agents more proactive. Humans always set it. An agent that knows the goal can bring the team useful work toward it.
  • Build trust over time. Grant autonomy in proportion to demonstrated reliability, then expand it deliberately.

Exercises

Draft your roster

Why? Your own team has the same kinds of jobs.

  1. Name a project starting soon and the people on it.
  2. Open the prompt below and fill in the brackets.
  3. Mark one job you would not hand to an agent yet.

Here's my team and a project we're starting: [team members and what each is good at; the project and its deadline]. Propose a roster for a human-agent team that includes one shared AI agent like you. For each job, say who leads (a named person or the agent) and who drafts or prepares. Add how often it runs and how the work gets checked.

Keep every decision that needs judgment with a person and say which ones those are. Finish with the one-sentence north star you think this team is working toward, so I can correct it.

Lesson reflection

  • Which recurring job on your team has no clear owner today?
  • Who on your team would say yes or no to an agent's unrequested proposal?

What's next

Next: five questions that tell you whether your organization is ready for a team like this.