Loading
In this lessonBy the end, you’ll be able to
  • Explain how work changes when your team moves from single-player AI to multiplayer AI
  • Identify the specific team norms that help multiplayer agents support your team effectively

Meet the Lantern team, a group about to launch a health tracker app. To date, they've been using AI in single-player mode. See how that impacts their work, especially as the team grows.

From super suit to shared room

Loading

Single-player AI is like putting on a super suit at work: it makes you faster on your own tasks, but information can get siloed easily. When agents and humans on a team work in a shared space together, that dynamic changes.

When someone asks AI to summarize the decisions from the meeting or update the calendar, every human and agent in the shared space can see it.

Over time, this becomes knowledge the team can build on. It allows humans and agents to work proactively in service of a common goal.

Try it: see the impact of moving from single-player AI to multiplayer AI

Drag the team size and switch how the team uses AI. Watch what gets duplicated.

Loading

Key takeaways

  • Single-player AI speeds up an individual, but it can also silo information from the team. Multiplayer AI ensures that humans and agents work side by side with shared context.
  • The faster a team grows, the greater the impact siloed context can have on agent performance.
  • When agents and humans work together in a shared space, agents are able to be more proactive and personalized.

Exercises

Find your team's repeats

Why? You just watched repeat answers pile up on a made-up team. Now find yours.

  1. List three questions your team asks most weeks.
  2. Open the prompt below and paste the list in.
  3. Keep the answer for the last lesson.

I lead a team of [number] people and today we each use AI on our own. Here are three questions that come up on our team most weeks: [paste your list].

For each one, ask me who else on the team probably asks it too, then describe what goes wrong when our answers differ. Finally, say what would change if one shared AI agent like you answered it once where everyone could see it. Keep it to a short table.

Lesson reflection

  • Where has single-player AI made you faster in a way the rest of your team never sees?
  • If an agent could see your team's shared space today, what would you want it to notice first?

What's next

Next: what a multiplayer agent is made of, part by part.